# csharp-lsp

C# language server for Claude Code, providing code intelligence and diagnostics.

## Supported Extensions
`.cs`

## Installation

### Via .NET tool (recommended)
```bash
dotnet tool install --global csharp-ls
```

### Via Homebrew (macOS)
```bash
brew install csharp-ls
```

## Requirements
- .NET SDK 6.0 or later

## More Information
- [csharp-ls GitHub](https://github.com/razzmatazz/csharp-language-server)
- [.NET SDK Download](https://dotnet.microsoft.com/download)
